Chapter 08

Appendix

Chapter 08
7 min remaining

Project-level CLAUDE.md structure example

Example project-level CLAUDE.md structure

# Project Feline - Cloud Task Scheduler

## Development Environment
- Use Node.js 18+ with nvm for version management
- Run `npm run setup` for initial environment configuration
- All database changes require migration files in `/migrations`

## Claude Code Guidelines
- Always run tests before committing: `npm test`
- Use TypeScript for all new modules
- Follow our API naming convention: `/api/v2/tasks/{resource}`
- Security: Never commit API keys or database credentials in code

## Architecture Notes
- Task scheduling uses Redis queues for job management
- All external API calls must include retry logic and timeouts
- Database queries should use connection pooling for performance

## Current Sprint Focus
- Implementing distributed task execution
- Focus on fault-tolerance and recovery patterns
- All scheduling logic requires unit tests + integration tests

Test-driven development with Claude Code: User authentication system example

Step 1: Define requirements with Claude Code

# Terminal command to Claude Code

claude-code --task "Create comprehensive tests for a user authentication system with registration, login, password reset, and JWT token management"

Claude Code response

# tests/test_auth_system.py
import pytest
import jwt
from datetime import datetime, timedelta
from unittest.mock import Mock, patch
from auth_system import AuthSystem, User, AuthenticationError, ValidationError

class TestUserAuthentication:
    @pytest.fixture
    def auth_system(self):
        return AuthSystem(secret_key="test_secret", db_connection=Mock())

    @pytest.fixture
    def valid_user_data(self):
        return {
            "email": "user@example.com",
            "password": "SecurePass123!",
            "confirm_password": "SecurePass123!"
        }

    # Registration Tests
    def test_register_user_success(self, auth_system, valid_user_data):
        """Test successful user registration"""
        with patch.object(auth_system.db, 'user_exists', return_value=False):
            with patch.object(auth_system.db, 'create_user', return_value=True):
                result = auth_system.register(**valid_user_data)
                assert result['success'] == True
                assert result['user_id'] is not None
                assert result['message'] == "User registered successfully"

    def test_register_user_duplicate_email(self, auth_system, valid_user_data):
        """Test registration with existing email"""
        with patch.object(auth_system.db, 'user_exists', return_value=True):
    def test_register_invalid_email_format(self, auth_system):
        """Test registration with invalid email format"""
        invalid_data = {
            "email": "invalid-email",
            "password": "SecurePass123!",
            "confirm_password": "SecurePass123!"
        }
        with pytest.raises(ValidationError) as exc_info:
            auth_system.register(**invalid_data)
        assert "Invalid email format" in str(exc_info.value)

    def test_register_weak_password(self, auth_system):
        """Test registration with weak password"""
        weak_password_data = {
            "email": "user@example.com",
            "password": "123",
            "confirm_password": "123"
        }
        with pytest.raises(ValidationError) as exc_info:
            auth_system.register(**weak_password_data)
        assert "Password must be at least 8 characters" in str(exc_info.value)

    # Login Tests
    def test_login_success(self, auth_system):
        """Test successful login with valid credentials"""
        mock_user = Mock()
        mock_user.id = 1
        mock_user.email = "user@example.com"
        mock_user.password_hash = "$2b$12$hashed_password"

        with patch.object(auth_system.db, 'get_user_by_email', return_value=mock_user):
            with patch.object(auth_system, '_verify_password', return_value=True):
                result = auth_system.login("user@example.com", "correct_password")
                assert result['success'] == True
                assert 'access_token' in result
                assert 'refresh_token' in result
                assert result['user']['email'] == "user@example.com"

    def test_login_invalid_credentials(self, auth_system):
        """Test login with invalid credentials"""
        with patch.object(auth_system.db, 'get_user_by_email', return_value=None):
            with pytest.raises(AuthenticationError) as exc_info:
                auth_system.login("nonexistent@example.com", "any_password")
            assert "Invalid credentials" in str(exc_info.value)

    def test_login_wrong_password(self, auth_system):
        """Test login with correct email but wrong password"""
        mock_user = Mock()
        mock_user.email = "user@example.com"

        with patch.object(auth_system.db, 'get_user_by_email', return_value=mock_user):
            with patch.object(auth_system, '_verify_password', return_value=False):
                with pytest.raises(AuthenticationError) as exc_info:
                    auth_system.login("user@example.com", "wrong_password")
                assert "Invalid credentials" in str(exc_info.value)

    # JWT Token Tests
    def test_generate_access_token(self, auth_system):
        """Test JWT access token generation"""
        user_id = 1
        token = auth_system.generate_access_token(user_id)

        decoded = jwt.decode(token, "test_secret", algorithms=["HS256"])
        assert decoded['user_id'] == user_id
        assert decoded['type'] == 'access'
        assert 'exp' in decoded

    def test_verify_valid_token(self, auth_system):
        """Test verification of valid JWT token"""
        user_id = 1
        token = auth_system.generate_access_token(user_id)

        result = auth_system.verify_token(token)
        assert result['valid'] == True
        assert result['user_id'] == user_id

    def test_verify_expired_token(self, auth_system):
        """Test verification of expired JWT token"""
        # Create token that expires in -1 hour
        payload = {
            'user_id': 1,
            'type': 'access',
            'exp': datetime.utcnow() - timedelta(hours=1)
        }
        expired_token = jwt.encode(payload, "test_secret", algorithm="HS256")
        result = auth_system.verify_token(expired_token)
        assert result['valid'] == False
        assert result['error'] == 'Token expired'

    # Password Reset Tests
    def test_request_password_reset(self, auth_system):
        """Test password reset request"""
        mock_user = Mock()
        mock_user.id = 1
        mock_user.email = "user@example.com"

        with patch.object(auth_system.db, 'get_user_by_email', return_value=mock_user):
            with patch.object(auth_system, '_send_reset_email') as mock_send:
                result = auth_system.request_password_reset("user@example.com")
                assert result['success'] == True
                mock_send.assert_called_once()

    def test_reset_password_success(self, auth_system):
        """Test successful password reset with valid token"""
        reset_token = "valid_reset_token"
        new_password = "NewSecurePass123!"

        with patch.object(auth_system, '_verify_reset_token', return_value={'valid': True, 'user_id': 1}):
            with patch.object(auth_system.db, 'update_password', return_value=True):
                result = auth_system.reset_password(reset_token, new_password)
                assert result['success'] == True
                assert result['message'] == "Password reset successfully"

Step 2: Run tests (they should fail)

# Run the tests - they will fail because implementation doesn't exist yet
pytest tests/test_auth_system.py -v

# Expected output: All tests fail with ImportError or similar

Step 3: Generate implementation with Claude Code

claude-code --task "Implement the AuthSystem class to pass all the existing tests. Focus on security best practices for password hashing and JWT token management."

Claude Code response

# auth_system.py
import bcrypt
import jwt
import re
from datetime import datetime, timedelta
from typing import Dict, Optional, Any
import secrets
import smtplib
from email.mime.text import MIMEText

class AuthenticationError(Exception):
    """Raised when authentication fails"""
    pass

class ValidationError(Exception):
    """Raised when input validation fails"""
    pass

class User:
    def __init__(self, id: int, email: str, password_hash: str):
        self.id = id
        self.email = email
        self.password_hash = password_hash

class AuthSystem:
    def __init__(self, secret_key: str, db_connection,
                 access_token_expire_hours: int = 1,
                 refresh_token_expire_days: int = 30):
        self.secret_key = secret_key
        self.db = db_connection
        self.access_token_expire_hours = access_token_expire_hours
        self.refresh_token_expire_days = refresh_token_expire_days

        # Password requirements
        self.min_password_length = 8
        self.password_pattern = r'^(?=.*[a-z])(?=.*[A-Z])(?=.*\d)(?=.*[@$!%*?&])[A-Za-z\d@$!%*?&]'

    def register(self, email: str, password: str, confirm_password: str) -> Dict[str, Any]:
        """Register a new user"""
        # Validate input
        self._validate_registration_input(email, password, confirm_password)

        # Check if user already exists
        if self.db.user_exists(email):
            raise ValidationError("Email already registered")

        # Hash password
        password_hash = bcrypt.hashpw(password.encode('utf-8'), bcrypt.gensalt()).decode('utf-8')

        # Create user in database
        user_id = self.db.create_user(email, password_hash)

        return {
            'success': True,
            'user_id': user_id,
            'message': 'User registered successfully'
        }

    def login(self, email: str, password: str) -> Dict[str, Any]:
        """Authenticate user and return tokens"""
        # Get user from database
        user = self.db.get_user_by_email(email)
        if not user:
            raise AuthenticationError("Invalid credentials")

        # Verify password
        if not self._verify_password(password, user.password_hash):
            raise AuthenticationError("Invalid credentials")

        # Generate tokens
        access_token = self.generate_access_token(user.id)
        refresh_token = self.generate_refresh_token(user.id)

        return {
            'success': True,
            'access_token': access_token,
            'refresh_token': refresh_token,
            'user': {
                'id': user.id,
                'email': user.email
            }
        }

    def generate_access_token(self, user_id: int) -> str:
        """Generate JWT access token"""
        payload = {
            'user_id': user_id,
            'type': 'access',
            'exp': datetime.utcnow() + timedelta(hours=self.access_token_expire_hours),
            'iat': datetime.utcnow()
        }
        return jwt.encode(payload, self.secret_key, algorithm='HS256')

    def generate_refresh_token(self, user_id: int) -> str:
        """Generate JWT refresh token"""
        payload = {
            'user_id': user_id,
            'type': 'refresh',
            'exp': datetime.utcnow() + timedelta(days=self.refresh_token_expire_days),
            'iat': datetime.utcnow()
        }
        return jwt.encode(payload, self.secret_key, algorithm='HS256')

    def verify_token(self, token: str) -> Dict[str, Any]:
        """Verify JWT token"""
        try:
            payload = jwt.decode(token, self.secret_key, algorithms=['HS256'])
            return {
                'valid': True,
                'user_id': payload['user_id'],
                'type': payload['type']
            }
        except jwt.ExpiredSignatureError:
            return {'valid': False, 'error': 'Token expired'}
        except jwt.InvalidTokenError:
            return {'valid': False, 'error': 'Invalid token'}

    def request_password_reset(self, email: str) -> Dict[str, Any]:
        """Request password reset"""
        user = self.db.get_user_by_email(email)
        if not user:
            # Don't reveal if email exists or not
            return {'success': True, 'message': 'Reset instructions sent if email exists'}

        # Generate reset token
        reset_token = self._generate_reset_token(user.id)

        # Send reset email
        self._send_reset_email(user.email, reset_token)

        return {'success': True, 'message': 'Reset instructions sent'}

    def reset_password(self, reset_token: str, new_password: str) -> Dict[str, Any]:
        """Reset user password with token"""
        # Verify reset token
        token_data = self._verify_reset_token(reset_token)
        if not token_data['valid']:
            raise AuthenticationError("Invalid or expired reset token")

        # Validate new password
        self._validate_password(new_password)

        # Hash new password
        password_hash = bcrypt.hashpw(new_password.encode('utf-8'), bcrypt.gensalt()).decode('utf-8')

        # Update password in database
        self.db.update_password(token_data['user_id'], password_hash)

        return {'success': True, 'message': 'Password reset successfully'}

    def _validate_registration_input(self, email: str, password: str, confirm_password: str):
        """Validate registration input"""
        if not self._is_valid_email(email):
            raise ValidationError("Invalid email format")

        if password != confirm_password:
            raise ValidationError("Passwords do not match")

        self._validate_password(password)

    def _validate_password(self, password: str):
        """Validate password strength"""
        if len(password) < self.min_password_length:
            raise ValidationError(f"Password must be at least {self.min_password_length} characters")

        if not re.match(self.password_pattern, password):
            raise ValidationError("Password must contain uppercase, lowercase, digit, and special character")

    def _is_valid_email(self, email: str) -> bool:
        """Validate email format"""
        pattern = r'^[a-zA-Z0-9._%+-]+@[a-zA-Z0-9.-]+\.[a-zA-Z]{2,}$'
        return bool(re.match(pattern, email))

    def _verify_password(self, password: str, password_hash: str) -> bool:
        """Verify password against hash"""
        return bcrypt.checkpw(password.encode('utf-8'), password_hash.encode('utf-8'))

    def _generate_reset_token(self, user_id: int) -> str:
        """Generate password reset token"""
        payload = {
            'user_id': user_id,
            'type': 'reset',
            'exp': datetime.utcnow() + timedelta(hours=1),  # 1 hour expiry
            'iat': datetime.utcnow()
        }
        return jwt.encode(payload, self.secret_key, algorithm='HS256')

    def _verify_reset_token(self, token: str) -> Dict[str, Any]:
        """Verify password reset token"""
        try:
            payload = jwt.decode(token, self.secret_key, algorithms=['HS256'])
            if payload['type'] != 'reset':
                return {'valid': False, 'error': 'Invalid token type'}
            return {'valid': True, 'user_id': payload['user_id']}
        except jwt.ExpiredSignatureError:
            return {'valid': False, 'error': 'Token expired'}
        except jwt.InvalidTokenError:
            return {'valid': False, 'error': 'Invalid token'}

    def _send_reset_email(self, email: str, reset_token: str):
        """Send password reset email"""
        # In production, implement actual email sending
        # For now, this is a placeholder
        pass

Step 4: Run tests again (green phase)

pytest tests/test_auth_system.py -v

# Expected output: All tests pass!

Step 5: Refactor and enhance with Claude Code

claude-code --task "Review the authentication system for security improvements, add rate limiting for login attempts, and enhance error handling. Maintain all existing test compatibility"

Content-rich prompt example

Define requirements with Claude Code

claude-code --task "Debug authentication failure in user dashboard - getting 500 errors on login attempts"

Environment information

  • Operating system: macOS Sonoma 14.2.1
  • Node.js version: v18.17.1
  • npm version: 9.8.1
  • Framework: Express.js v4.18.2
  • Database: PostgreSQL 15.3
  • Key dependencies:
    • jsonwebtoken: ^9.0.2
    • bcryptjs: ^2.4.3
    • pg: ^8.11.3
    • express-rate-limit: ^6.10.0

Full error information

Error: Authentication failed during login process
    at UserController.login (/Users/dev/myapp/controllers/userController.js:45)
    at Layer.handle [as handle_request] (/Users/dev/myapp/node_modules/express/lib/router/layer.js:95)
    at next (/Users/dev/myapp/node_modules/express/lib/router/route.js:144)
    at Route.dispatch (/Users/dev/myapp/node_modules/express/lib/router/route.js:114)
    at Layer.handle [as handle_request] (/Users/dev/myapp/node_modules/express/lib/router/layer.js:95)
    at /Users/dev/myapp/node_modules/express/lib/router/index.js:284
    at Function.process_params (/Users/dev/myapp/node_modules/express/lib/router/index.js:346)
    at next (/Users/dev/myapp/node_modules/express/lib/router/index.js:280)
    at /Users/dev/myapp/middleware/auth.js:23
    at Layer.handle [as handle_request] (/Users/dev/myapp/node_modules/express/lib/router/layer.js:95)

Database connection error in logs:
[2024-01-15 14:23:15] ERROR: connection to server at "localhost" (127.0.0.1), port 5432 failed: FATAL:  password authentication failed for user "myapp_user"
[2024-01-15 14:23:15] ERROR: Query execution failed - relation "users" does not exist

Browser console error

POST http://localhost:3000/api/auth/login 500 (Internal Server Error)
Uncaught (in promise) Error: Request failed with status code 500
    at createError (createError.js:16:1)
    at settle (settle.js:17:1)
    at XMLHttpRequest.onloadend (xhr.js:66:1)

Reproduction steps

  1. Start the application: npm run dev
  2. Navigate to http://localhost:3000/dashboard
  3. Enter credentials: testuser@example.com / password123
  4. Click "Sign In" button
  5. Observe 500 error in browser network tab

Check terminal logs showing database connection failure

Expected vs. actual behavior

  • Expected: User successfully logs in, receives JWT token, and redirects to /dashboard with 200 status
  • Actual: Login attempt returns 500 status with "Authentication failed" message, user remains on login page

Relevant code files

controllers/userController.js (Login method causing error):

const bcrypt = require('bcryptjs');
const jwt = require('jsonwebtoken');
const User = require('../models/User');

exports.login = async (req, res) => {
  try {
    const { email, password } = req.body;

    // Find user by email
    const user = await User.findByEmail(email);
    if (!user) {
      return res.status(401).json({ message: 'Invalid credentials' });
    }

    // Verify password
    const isValidPassword = await bcrypt.compare(password, user.password_hash);
    if (!isValidPassword) {
      return res.status(401).json({ message: 'Invalid credentials' });
    }

    // Generate JWT token - LINE 45 WHERE ERROR OCCURS
    const token = jwt.sign(
      { userId: user.id, email: user.email },
      process.env.JWT_SECRET,
      { expiresIn: '24h' }
    );

    res.json({
      message: 'Login successful',
      token: token,
      user: { id: user.id, email: user.email }
    });

  } catch (error) {
    console.error('Login error:', error);
    res.status(500).json({ message: 'Authentication failed' });
  }
};

config/database.js (Database configuration)

const { Pool } = require('pg');

const pool = new Pool({
  user: process.env.DB_USER || 'myapp_user',
  host: process.env.DB_HOST || 'localhost',
  database: process.env.DB_NAME || 'myapp_db',
  password: process.env.DB_PASSWORD || 'defaultpassword',
  port: process.env.DB_PORT || 5432,
});

module.exports = pool;

current .env file

NODE_ENV=development
PORT=3000
JWT_SECRET=your-secret-key-here
DB_USER=myapp_user
DB_HOST=localhost
DB_NAME=myapp_db
DB_PASSWORD=wrongpassword123
DB_PORT=5432

Database schema (users table)

CREATE TABLE users (
  id SERIAL PRIMARY KEY,
  email VARCHAR(255) UNIQUE NOT NULL,
  password_hash VARCHAR(255) NOT NULL,
  created_at TIMESTAMP DEFAULT CURRENT_TIMESTAMP,
  updated_at TIMESTAMP DEFAULT CURRENT_TIMESTAMP
);

Visual context

  • Login form UI: Standard email/password form with "Sign In" button
  • Network tab: Shows POST request to /api/auth/login returning 500 status
  • Console output: Application starts successfully on port 3000, but database connection fails immediately when login is attempted

Additional context

  • This worked fine yesterday before I updated some dependencies
  • PostgreSQL service is running (confirmed with brew services list)
  • Database exists and user table has test data
  • Same issue occurs with different user accounts
  • Problem started after running npm update this morning

What I've tried

  1. Restarted PostgreSQL service
  2. Verified database credentials manually with psql
  3. Checked that users table exists and has data
  4. Cleared npm cache and reinstalled node_modules
  5. Rolled back to previous git commit - issue persists

Please help identify the root cause and provide a fix that addresses both the database connection issue and any potential problems in the authentication flow.

Well-structured prompt example

Comprehensive Claude Code prompt: Building a REST API for user management

claude-code --task "Build a complete REST API for user management with authentication, validation, and comprehensive testing"

Project requirements

Tech stack

  • Runtime: Node.js v18+ with Express.js framework
  • Database: PostgreSQL with raw SQL queries (no ORM)
  • Authentication: JWT tokens with refresh token support
  • Validation: Input validation and sanitization
  • Testing: Jest with supertest for API testing
  • Security: Rate limiting, password hashing (bcrypt), CORS
  • Documentation: OpenAPI/Swagger specification

Functional requirements

Core user operations

  • Runtime: Node.js v18+ with Express.js framework
  • Database: PostgreSQL with raw SQL queries (no ORM)
  • Authentication: JWT tokens with refresh token support
  • Validation: Input validation and sanitization
  • Testing: Jest with supertest for API testing
  • Security: Rate limiting, password hashing (bcrypt), CORS
  • Documentation: OpenAPI/Swagger specification

Expected API endpoints

POST   /api/auth/register         - Register new user
POST   /api/auth/login            - User login
POST   /api/auth/logout           - User logout
POST   /api/auth/refresh          - Refresh JWT token
POST   /api/auth/forgot-password  - Request password reset
POST   /api/auth/reset-password   - Reset password with token

GET    /api/users/profile         - Get current user profile
PUT    /api/users/profile         - Update current user profile
DELETE /api/users/profile         - Delete current user account
PUT    /api/users/change-password - Change user password

GET    /api/admin/users           - List all users (admin only)
GET    /api/admin/users/:id       - Get specific user (admin only)
PUT    /api/admin/users/:id/status - Update user status (admin only)
DELETE /api/admin/users/:id       - Delete user (admin only)

Data model requirements

// User entity should include:
{
  id: "UUID primary key",
  email: "unique, validated email address",
  password_hash: "bcrypt hashed password",
  first_name: "required string, 2-50 characters",
  last_name: "required string, 2-50 characters",
  role: "enum: 'user' | 'admin', default 'user'",
  status: "enum: 'active' | 'inactive' | 'suspended', default 'active'",
  email_verified: "boolean, default false",
  last_login: "timestamp, nullable",
  created_at: "timestamp, auto-generated",
  updated_at: "timestamp, auto-updated"
}

Security requirements

  • Password strength validation (min 8 chars, uppercase, lowercase, number, special char)
  • Rate limiting: 5 login attempts per 15 minutes per IP
  • JWT tokens expire after 1 hour, refresh tokens after 7 days
  • Input sanitization against XSS and SQL injection
  • CORS configuration for frontend integration
  • Request logging for security auditing

Validation requirements

  • Email format validation with proper regex
  • Required field validation for all inputs
  • Data type validation and length constraints
  • Duplicate email prevention
  • Password confirmation matching during registration

Error handling

  • Consistent error response format across all endpoints
  • Appropriate HTTP status codes (200, 201, 400, 401, 403, 404, 409, 500)
  • Detailed error messages for development, generic for production
  • Request validation errors with field-specific messages

Expected response formats

// Success response format:
{
  "success": true,
  "data": {...},
  "message": "Operation completed successfully"
}

// Error response format:
{
  "success": false,
  "error": {
    "code": "VALIDATION_ERROR",
    "message": "Invalid input provided",
    "details": [
      {
        "field": "email",
        "message": "Email format is invalid"
      }
    ]
  }
}

Database schema: Create PostgreSQL tables with proper indexing, constraints, and relationships. Include migration scripts for easy setup.

Testing requirements

  • Unit tests for all service functions
  • Integration tests for all API endpoints
  • Test data factories for consistent test setup
  • Positive and negative test cases
  • Authentication and authorization test scenarios
  • Minimum 90% code coverage

Additional features

  • Environment-based configuration (development, staging, production)
  • Request/response logging middleware
  • Health check endpoint (GET /api/health)
  • API versioning support (/api/v1/...)
  • Pagination for user listing endpoints
  • Basic search functionality for admin user management

Project structure

Organize code with clean architecture:

/src
  /controllers    - Request handling logic
  /services       - Business logic layer
  /models         - Data access layer
  /middleware     - Custom middleware (auth, validation, etc.)
  /routes         - API route definitions
  /utils          - Helper functions
  /config         - Configuration files
  /validators     - Input validation schemas
/tests          - Test files mirroring src structure
/docs           - API documentation
/migrations     - Database schema migrations

Deliverables Expected

  1. Complete Express.js application with all endpoints implemented
  2. PostgreSQL database schema with setup scripts
  3. Comprehensive test suite with high coverage
  4. API documentation (Swagger/OpenAPI spec)
  5. README with setup instructions and API usage examples
  6. Docker configuration for easy deployment
  7. Example environment configuration files
  8. Postman collection for API testing

Performance Considerations

  • Database connection pooling
  • Efficient query patterns with proper indexing
  • Response caching where appropriate
  • Request timeout handling
  • Memory usage optimization

Development Standards

  • ESLint configuration with consistent code style
  • Proper error handling throughout the application
  • Comprehensive logging for debugging
  • Clear code comments and documentation
  • Git-ready project with proper .gitignore

Please implement this as a production-ready API that follows Node.js and REST API best practices, with emphasis on security, maintainability, and comprehensive testing.