Chapter 03

Rolling out agentic coding at your organization

Chapter 03
32 min remaining

The most successful agentic coding rollouts follow a deliberate expansion strategy that builds expertise and enthusiasm organically. Here's what we've seen work:

Start with power users

Begin with a pilot group of 20-50 developers who are already comfortable with AI-assisted tools. These aren't just your early adopters—they're your future agentic coding champions. Task them with:

  • Ask them to spend time using Claude Code for common use cases. This is the best way to realize what customizations are useful and make sure the tool works well with your codebase.
  • Creating custom slash commands in Claude Code tailored to your organization's codebase and standards, such as /migrate-db for database schema updates, /add-feature with company-specific boilerplate, and /fix-security for common vulnerability patches.
  • Creating documentation files with your coding standards, outlining gotchas, and highlighting best practices via CLAUDE.md files, special files that Claude automatically pulls into context when starting a new conversation (Remember: take time to iterate on your CLAUDE.md files as you would any other agentic prompt. The devil is in the details!)
  • Identifying repetitive coding workflows that Claude Code can automate by engaging with development teams, DevOps engineers, and technical leads across the organization to understand their pain points - such as boilerplate code generation, test suite creation, documentation updates, code refactoring tasks, API client generation, dependency updates, and routine bug fixes that consume significant developer time
  • Establish a dedicated Slack or Teams channel for sharing best practices, troubleshooting issues, and broader discussion
  • Build wrapper scripts to handle authentication for third-party tools, like AWS and GCP

For more tips, check out our Eng Blog article (opens in new tab) on Claude Code best practices.

Launch with a hackathon

Rather than a phased rollout that leaves teams waiting their turn, unite your organization with a kick-off hackathon. Your pilot users become mentors, sharing prompts and techniques while everyone learns together. This creates network effects that accelerate adoption and organic learnings. Bonus points if you order pizzas to stave off hunger and drive participation.

Scale through internal expertise

As adoption grows, your pilot users evolve into internal consultants. Eventually, your organization will get to the place where they can run their own agentic coding workshops, with early adopters leading sessions and creating ongoing educational content inspired by their own learnings.

Sharing CLAUDE.md files

CLAUDE.md files are an ideal place for documenting repository etiquette, developer environment setup, and any unexpected behaviors particular to a given project. However, the real power of CLAUDE.md files emerges when they're shared strategically across teams and organizations, creating a knowledge layer that scales AI-powered development. Here are some best practices for using them at scale:

Create project-level CLAUDE.md files: Name it CLAUDE.md and check it into git so that you can share it across sessions and with your team. This simple practice transforms individual Claude Code sessions into team-aligned development experiences.

Commit to main branch: Place CLAUDE.md in your repository root and commit it to your main branch. This ensures every developer who clones the repository automatically inherits the project's Claude Code configuration and context.

Include in onboarding checklists: Make reviewing and understanding the project's CLAUDE.md file part of your developer onboarding process. New team members should understand not just the codebase, but how Claude Code should be used within the project context.

Version control like documentation: Treat CLAUDE.md changes with the same rigor as documentation updates. Include updates in pull requests when architectural decisions change, new development patterns emerge, or team conventions evolve.

Branch-specific variations: For projects with significantly different development patterns across branches (feature branches, release branches), consider branch-specific CLAUDE.md content that reflects the current development focus.

See the appendix for an example project-level CLAUDE.md structure.